Artifacts

Docs, decks, and dashboards that come back yours

Make polished content through a conversation with Claude. Steer and edit any time, share, or export.

Claude Design, Claude Slides, and Claude Docs are available in all plans.
Claude Dashboards is in beta on paid plans.
Claude Motion is in beta on Team and Enterprise.

01

Show your numbers

Claude Slides · Claude Dashboards (beta) · Claude Motion (beta)

02

Pitch and launch an idea

Claude Design · Claude Docs · Claude Slides · Claude Motion (beta)

03

Keep the team aligned

Claude Docs · Claude Dashboards (beta) · Claude Slides

Edit your way

Edit on the canvas or on your phone, leave a comment for Claude, or ask in the conversation.

Edit with your team

Share a link, private by default, and work on the same doc, deck, design, or dashboard with your team and Claude.

Export it

Download into common file types, including PowerPoint, Google Slides, PDF, MP4, HTML, and more.

Pass it on

Send visuals, slides, dashboards, and animations to the tools you already use and keep going there.

Start from a spreadsheet, a report, or a live connection to your CRM like Salesforce, or your data platforms. Get back the dashboard or deck that tells the story.

Prompt

Pull Q3 pipeline, closed-won, and churn for my accounts from Salesforce and make a 10-slide QBR deck for my regional leadership. Lead with the number against the target, then top wins, top risks, and next quarter's plan. Keep it to one chart per slide.

Made with

  • Claude Slides

Build your QBR deck from your Salesforce data

Connect Salesforce and ask for your readout. You get a deck that leads with the number against target, then top wins, top risks, and next quarter’s plan. Ready to edit.

Start with a rough idea. Get back the deck, mockup, or one-pager that makes the case.

Prompt

Find my weakest revenue month from last year and plan a promo to address it. Draft the strategy, generate the campaign assets in Canva, segment my list in HubSpot, and stage the send. Show me everything before anything goes out.

Made with

  • Claude Design

Plan and stage your next campaign

Start from your numbers in Intuit QuickBooks. Get a promotion plan, branded assets from Canva, and a send staged in HubSpot. You decide what goes out and when.

Collaborate on a single doc, deck, or dashboard you can keep current as things change.

Prompt

Turn our benefits outline into a Field Ops onboarding guide for the hires starting before the portal launch. Show the owner and status for each step, and change the guide when the program does.

Connectors

Made with

  • Claude Docs

Onboarding guides that stay current

Build from the benefits deck and process docs already in your Google Drive. When your benefits deck changes, ask Claude to update the guide. Everyone keeps the same link.

Artifacts

An artifact is anything Claude makes for you: a design, an animation, a deck, a document, a dashboard, or a small interactive tool. It opens beside your conversation. You can edit it, come back to it, and share it with a link.

Only you, until you share one. On Team and Enterprise plans, links stay inside your organization unless an Owner or Primary Owner turns on External sharing in Organization settings > Artifacts. On Free, Pro and Max plans, you can share with anyone who has the link.

Ask for one in any conversation with Claude, or start from the Artifacts tab. Everything you’ve made is saved in the Artifacts tab.

Claude Design, Claude Slides, and Claude Docs are included within every plan, including the Free plan. Claude Dashboards is in beta on paid plans. Claude Motion is in beta on Team and Enterprise plans. See the pricing page for details.

Claude Design, Claude Slides, and Claude Docs turn on by default on October 15, 2026, except in HIPAA-enabled organizations. Claude Dashboards and Claude Motion stay off until an admin enables them. Admins can manage each one in Organization settings > Artifacts.

Claude Artifacts | Claude by Anthropic